# Claude Tag Custom Gateway — Sample Implementation

**Sample code. Not maintained and not accepting contributions.** This
is a reference implementation of the gateway connection described in
the Claude Tag documentation under Federated cloud access, "Connect a
gateway". Federated cloud access is in public beta; an organization
Owner, or an admin with full Claude Tag management permission, connects
gateways in Claude Tag admin settings, with no Anthropic involvement. This code is meant to be read, adapted, and
reviewed against your own security requirements before any production
use. It is not a supported product.

## What it does

Anthropic calls your registered endpoint directly, attaching a Claude Tag
identity token to each request in the `Authorization` header as a bearer
token. This gateway:

1. **Validates** every incoming token — signature (ES256, against the
   published JWKS of the issuer the token names), exact match against
   the accepted issuers, your registered audience, and expiry. Anything
   that fails is rejected with a generic 401.
2. **Maps** the verified claims to a principal in your system, from a
   config file — exact-match on the token subject (preferred), an
   optional organization-wide mapping by subject prefix, and a
   `slack_channel_id`-based mapping shown as an alternative.
3. **Serves a discovery route** (`GET /list-services`) so the agent can
   learn at runtime what this gateway offers — one useful pattern for
   making a gateway discoverable to the model.
4. **Answers a readiness probe** at the root (`GET /` or `POST /`) that
   only confirms the caller's token is valid and maps to a principal.
5. **Proxies** requests to mapped downstream services
   (`/services/{name}/...`), injecting a downstream credential from an
   environment variable. The Claude Tag token itself is never forwarded
   downstream.
6. **Logs every authorization decision** as one JSON line with the
   verified subject, so you can read an agent's full subject from the
   log after its first request. Copy a subject into your config only if
   it starts with your organization's Subject prefix. The token itself
   is never logged.

## Layout

```
gateway/constants.py   Default issuer URL, discovery path, key age limit, algorithm allowlist, subject prefixes, control agent id
gateway/jwks.py        OIDC discovery -> jwks_uri -> key cache, refresh on unknown kid
gateway/auth.py        Accepted issuer list, bearer extraction, the four verify checks
gateway/mapping.py     Config-file claims -> principal -> allowed services
gateway/access_log.py  One JSON line per authorization decision, never the token
gateway/main.py        App factory, / readiness, /list-services, /services/{name}/{path} proxy
config.example.yaml    Example mapping config with deliberately fake IDs, plus the
                       reserved connection-check control subject
tests/                 Offline test harness with locally generated throwaway keys
```

## Quickstart

```bash
python3 -m venv .venv && .venv/bin/pip install -r requirements-dev.txt
.venv/bin/python -m pytest          # all tests run offline, no Anthropic dependency
cp config.example.yaml config.yaml  # then edit with your real values
.venv/bin/python -m uvicorn gateway.main:create_app --factory --port 8000
```

Or with Docker:

```bash
docker build -t claude-tag-gateway-sample .
docker run -p 8000:8000 \
  -v "$PWD/config.yaml:/app/config.yaml:ro" \
  -e EXAMPLE_API_TOKEN=... \
  claude-tag-gateway-sample
```

## How this maps to the documentation

Follow the "Connect a gateway" page with this code side by side.

### Step 1 — Choose your audience value

The audience is your gateway's public address: `https://` plus the host
name in lowercase, on the standard port, with no path, query string or
trailing slash, for example `https://gateway.example.com`. The console
accepts nothing else when you connect the gateway, and it is the exact
value every token's `aud` claim will carry. Put it in `config.yaml`
under `audience`. You register it yourself in Step 4; the console then
runs the connection check described under "The readiness route and
the connection check" below, unless you skip it with a recorded
reason. The console accepts only that address form whether or not you
skip the check.

### Step 2 — Validate tokens at your endpoint

`gateway/auth.py` and `gateway/jwks.py` implement four of the five
checks the documentation lists; the fifth, the subject check, is Step 3:

- **Signature** — keys are fetched from the `jwks_uri` named in the
  discovery document at `<issuer>/.well-known/openid-configuration`,
  for each accepted issuer (by default only
  `https://identity.anthropic.com/agents`). The key set is chosen by the
  token's `iss` claim, so a key published by one issuer never verifies
  a token that names another. Only ES256 is accepted. On an unknown key
  id the key cache refreshes once before rejecting, which absorbs key
  rotation (the documentation's troubleshooting advice, implemented).
- **Issuer** — exactly one of the accepted issuers; see "Accepted
  issuers" below.
- **Audience** — the value you registered. On the wire the audience claim
  is a JSON array with one element, which is standard JWT; the code uses
  the library's audience check rather than comparing raw claim text, as
  the documentation recommends.
- **Expiry** — tokens live 10 minutes. The documentation allows up to
  60 seconds of clock skew; this sample grants none (`leeway=0` in
  `gateway/auth.py`), so keep the gateway's clock synchronized.

The test suite (`tests/`) makes the documentation's verification list
runnable: it mints tokens with locally generated throwaway keys and verifies the
gateway rejects wrong-audience, bad-signature, and expired tokens (plus
wrong issuer, `alg=none`, unknown key id, and missing claims) and
accepts a valid token against a local JWKS. `tests/test_issuers.py`
covers the accepted issuer list: the default, one explicit issuer, two
issuers verified with their own keys, a token naming an issuer that is
not listed, and a token signed with another issuer's key. Everything
runs offline.

#### Accepted issuers

By default the gateway accepts tokens from
`https://identity.anthropic.com/agents` only. To accept a different
issuer, set the environment variable `CLAUDE_TAG_ISSUER`. To accept
several, set `CLAUDE_TAG_ISSUERS` to a comma-separated list of every
issuer to accept; it takes precedence over the singular variable.

Every entry must be an https URL with no trailing slash, and a token's
`iss` claim must equal an entry exactly. The gateway keeps a separate
key set per issuer, fetched from that issuer's own discovery document,
and refuses to start on a malformed list. With Docker, pass the variable
with `-e CLAUDE_TAG_ISSUERS=...` on the `docker run` line.

**Retired issuer.** Claude Tag tokens used to come from
`https://identity.anthropic.com/claude-tag`. That issuer is retired:
its discovery document and signing keys are no longer published.
Tokens from the current issuer are not affected. If you added the
retired issuer to `CLAUDE_TAG_ISSUERS` or `CLAUDE_TAG_ISSUER`, remove
it and restart the gateway.

### Step 3 — Map subjects to principals

The token subject identifies one agent:
`wimse://identity.anthropic.com/org/<YOUR_ORG_ID>/agent/<AGENT_ID>`.
The **Connect a gateway** dialog in Claude Tag admin settings shows your
organization's **Subject prefix**,
`wimse://identity.anthropic.com/org/<YOUR_ORG_ID>/agent/` (your
organization ID is the `org_` segment), and the **Control subject** the
connection check uses. The console does not list agent IDs (`cagt_`):
this gateway's authorization log records the subject of every request
whose token verified, including requests it rejects as unmapped, so you
can read an agent's full subject there after its first call. Copy a
subject from the log only if it starts with your Subject prefix. Check
the subject in this order:

1. **Pin the exact agent subjects** when your use case allows it. This
   is the default and the strongest check: put exact-match entries in
   `config.yaml` under `principals`. Add only subjects that start with
   your Subject prefix. You update an entry when its channel is recreated
   (see the caveat below).
2. **Otherwise, at minimum require your organization.** Either require
   your organization's prefix on `sub`, which is the opt-in
   `organization_principals` entry described below, or check `iss`
   together with the `tenant` claim (your organization ID). This sample
   does not implement the `tenant` check.

A mapping keyed on the token's `slack_channel_id` claim is also shown,
commented out, under `channel_principals` — a custom endpoint can authorize on any
claim because it verifies the full token itself, but a channel mapping
checks neither the agent nor the organization, so it is the weakest
option; prefer the subject checks above. The claim is present only when
Claude is acting in one Slack channel; a token for a workspace-wide
request has none, and that token matches no `channel_principals` entry.

If you do not know an agent's ID yet, its first request is rejected with
403 and the gateway logs the full subject (see "Authorization log"
below). Compare the subject with the Subject prefix in the **Connect a
gateway** dialog. Copy it into `config.yaml` only if it starts with that
prefix. The log can also show agents of other organizations, so never
add a subject with any other prefix. If you have already pinned subjects
from the log, check them the same way and remove any that do not match.

To give every agent in your organization the same access without
pinning each one, add an `organization_principals` entry keyed by your
organization's subject prefix,
`wimse://identity.anthropic.com/org/<YOUR_ORG_ID>/agent/` — everything
in your agents' subjects up to and including `/agent/` (shown as
"Subject prefix" where you register the gateway). The example config has
a commented-out entry. The prefix must be complete and end in
`/agent/`; the gateway refuses to start on any other value, so one
organization ID can never match another that merely starts with the
same characters. Exact pins take precedence over the organization entry,
so a pinned agent keeps its own services; the organization entry in turn
takes precedence over `channel_principals`. The reserved
control agent of the connection check is never matched by an
organization entry, so it cannot inherit your organization's services;
keep its exact pin. A token for an agent in any other organization does
not match the prefix and is rejected with 403, which is what the
connection check's wrong-subject probe verifies.

**Channel lifecycle caveat:** an agent's identity is tied to its
channel. Deleting and recreating a channel — even with the same name —
creates a new agent with a new subject, and pinned mappings stop
matching with no other warning. If that happens, read the new subject
from the authorization log (the recreated channel's first request is
logged as `unmapped_subject`), check that it starts with your Subject
prefix, and update `config.yaml`. An organization mapping keeps working
across recreation.

### Step 4 — Connect the gateway in the console and verify end to end

In Claude Tag admin settings (`claude.ai/admin-settings/claude-tag`),
open **Federated cloud access** and, in the **Gateways** section, click
**Connect a gateway**. Enter the address from Step 1 in **Gateway
address**, select the **This gateway checks that each token's subject
belongs to your organization** checkbox, and click **Run check and
connect**. Select that checkbox only if the gateway rejects every
subject outside your organization: this sample does so through
`principals` and `organization_principals`; leave the optional
`channel_principals` mapping commented out (as the example config ships
it), because that mapping accepts a matching channel ID from any
organization. The check sends the two
probe requests described under "The readiness route and the connection
check" below, and both must get the expected answer.

Then add the gateway to an Access bundle attached to the scope of the
channels that should use it, and name the gateway in that scope's custom
instructions so Claude knows it exists, for example: "Internal APIs are
behind https://gateway.example.com. Call GET /list-services there to see
what is available." Anthropic does not review your configuration; the
connection check and your own verification are the safeguards.

To verify, start a new thread in a channel under that scope and ask
"@Claude call GET /list-services on https://gateway.example.com and
tell me what it returns", then confirm the authorization log shows an
accepted token whose subject mapped to the expected principal. Rejection
of wrong audiences, issuers, signatures and expired tokens is what the
test suite covers.

## The discovery route

Your gateway is most useful when the model can learn what it wraps and
how to use it. One useful pattern, served by this sample, is
`GET /list-services`, returning the services the calling agent's
principal may use. Name the gateway and the route in the custom
instructions of the scope whose bundle holds the gateway (Step 4 shows
an example line) so the agent reads it at runtime. An OpenAPI spec is an
equally valid shape.

## The readiness route and the connection check

`GET /` and `POST /` run the same token validation and principal mapping
as every other route and return `{"ok": true}` for a mapped agent, 403
for a valid token with no mapping, and 401 for any other token failure
(503 if the issuer's key set cannot be fetched). The request body is
ignored and nothing is forwarded. It reveals nothing a caller cannot
already learn from `GET /list-services`. It is not an unauthenticated
health check: a probe without a token gets 401.

The console's connection check (the code calls it the registration
test) posts to the gateway address with an empty body twice: once with a
token for a control agent in your organization, which must get 2xx, and
once with a token whose subject names another organization, which must
get 401 or 403. This route is what answers it, but two configuration
points are also required:

- The audience is the gateway's https root URL, with no path or query
  string; the check sends its requests to that address itself. The
  console accepts only that address form, whether or not you skip the
  check; skipping is for a gateway not yet reachable from the internet,
  and then no check runs.
- Add a `principals` entry for the control subject, with
  `allowed_services: []`, so the control token maps to a principal
  without reaching any service. Use the **Control subject** shown in the
  **Connect a gateway** dialog: a reserved test agent, the same in every
  organization, under your organization's prefix,
  `wimse://identity.anthropic.com/org/<YOUR_ORG_ID>/agent/cagt_01YcVfxkQb6JRzqk5kF2tNLh`.
  The example config carries it with a placeholder organization ID, so
  replace that ID with yours. Without this entry the control token gets
  403 and the check reports that the gateway rejects everything. An
  `organization_principals` entry never matches the reserved control
  agent, so this exact pin is still required when you use one.

Passing the check registers the gateway; Claude uses it once it is in an
Access bundle attached to a channel's scope and that scope's custom
instructions name its address (Step 4).

## Authorization log

Every authorization decision writes one JSON line to standard error
through Python's `logging` module, logger name `gateway.access`.
Accepted requests log at INFO with the verified subject and principal;
rejections log at WARNING with a reason: `invalid_token` (missing,
malformed, or failed verification; no subject is logged, because an
unverified token's claims cannot be trusted), `verification_unavailable`
(the issuer's key set could not be fetched, so the response was 503),
`unmapped_subject` (with the verified subject; no entry matches this
agent), `organization_not_in_config` (with the verified subject; your
control subject and `organization_principals` entries name other
organizations), or
`service_not_allowed` (with the subject, principal, and service; this
line follows the request's accepted line, because the token and mapping
passed before the service check failed).
The token is never written. If your process already configures logging,
the gateway adds no handler of its own; its lines go through your
handlers, with the `gateway.access` logger set to INFO.

Pin a logged subject only if it starts with your Subject prefix,
whatever its reason. The reason only compares the subject with your
config, so it does not replace that check. Other entries under
`principals` do not count as naming an organization. While your control
subject still holds the example's placeholder organization ID, your own
unmapped agents log `organization_not_in_config`. Replace it with the
Control subject from the **Connect a gateway** dialog. With neither a
control subject nor an `organization_principals` entry, every unmapped
agent logs `unmapped_subject`.

## Security properties of this sample

- Fails closed everywhere: no token, bad token, unmapped agent, unknown
  service, or a missing downstream credential all reject the request.
- ES256 only; `alg=none` and algorithm-confusion attempts are rejected
  before key lookup.
- Signing keys are kept per issuer and chosen by the token's `iss`
  claim, which must exactly equal an accepted issuer; a token naming any
  other issuer is rejected before key lookup, and a token is never
  checked against another issuer's keys.
- An issuer's fetched signing keys are trusted for at most one hour
  after the last successful fetch (the key age limit,
  `MAX_KEY_AGE_SECONDS` in `gateway/constants.py`). After that the
  gateway answers 503 for that issuer's tokens until a fetch succeeds, so
  an issuer outage cannot keep a withdrawn key accepted indefinitely.
  The gateway fetches only when a request arrives, so one that has been
  idle for longer than the limit refetches on its next request and
  answers 503 if that fetch fails.
- Error responses are generic and never echo token contents, and the
  authorization log records subjects only from tokens that verified.
- FastAPI's interactive documentation and OpenAPI routes (`/docs`,
  `/redoc`, `/openapi.json`) are turned off, so the gateway does not
  publish its route list.
- Request headers are forwarded on an allowlist (`Accept`,
  `Accept-Language`, `Content-Type`) and the `Authorization` header is
  replaced with the downstream credential, so the Claude Tag token is
  never forwarded to downstream services — and neither is
  caller-supplied trust context (`X-Forwarded-For`, `X-Real-IP`,
  `Forwarded`, and similar), which would otherwise arrive on the
  gateway's credentialed connection and let an authorized agent spoof
  its network identity to your services.
- The query string is forwarded as received, so repeated names, their
  order, and their encoding reach the service unchanged. Only characters
  a URL cannot carry are percent-encoded. The gateway does not read or
  check the query; validate it in your service.
- `/list-services` and `/services/{name}` answer directly, with or
  without a trailing slash. The gateway sends no redirect for a slash,
  because a redirect would name the address the gateway sees, which can
  differ from the address the agent called.
- Proxied path segments are decoded, checked for traversal (including
  multiply encoded forms), and re-encoded to one unambiguous encoding
  before the upstream URL is built. The check is deliberately
  conservative: it also rejects every character some class of upstream
  server is known to rewrite back into a traversal sequence, including
  ":" (stripped with the rest of an NTFS alternate data stream suffix
  on Windows/IIS-style servers). If a service you proxy legitimately
  uses ":" in paths (some APIs do, for example `resource:action`
  method names), remove `":"` from the rejection list in
  `sanitize_downstream_path` in `gateway/main.py` for your
  deployment; in exchange you accept the traversal risk on any upstream
  that strips a colon suffix, so only loosen this when no such server
  can sit behind the gateway.
- No secrets in config: downstream credentials come from environment
  variables named in the config, never values in it.
- Dependencies are pinned exactly in `requirements.txt`.
- All claim comparisons happen on signature-verified data via the JWT
  library, so no manual secret comparison exists in this code. If you add
  your own shared-secret check (for example an extra header), compare it
  with `hmac.compare_digest`, not `==`.

## Accepted known limitations

Known gaps, deliberately accepted in this sample; review them against
your own requirements before any production use:

- The optional channel-based agent mapping does not check the agent's
  organization. The cross-organization barrier in this gateway is the
  subject check, a pin on your own organization in `sub` (an exact pin
  or an `organization_principals` entry); the audience check is not
  one, because tokens minted for another organization can carry your
  gateway's audience. A channel mapping bypasses that barrier, so prefer
  subject pins.
- The key-set URL named by the issuer's discovery document is fetched
  wherever it points (any HTTPS host); it is not pinned to the
  issuer's own host.
- An issuer emptying its published key set does not take effect at
  once: previously fetched keys keep verifying tokens until they reach
  the key age limit above, and then that issuer's tokens get 503 until
  it publishes a usable key.

## Before production

At minimum: terminate TLS in front of the gateway, add rate limiting, ship
the authorization log somewhere you can search it, set the key age limit
(`MAX_KEY_AGE_SECONDS` in `gateway/constants.py`) to suit your own risk
(a shorter limit cuts how long a withdrawn key stays accepted while the
issuer cannot be reached; a longer one keeps the gateway answering
through a longer outage), pin your container base image by digest,
consider hash-pinned dependency
installs (`requirements.lock.txt` pins the full dependency tree with
hashes: `pip install --require-hashes -r requirements.lock.txt`), and
run your own security review. The subject prefix (`wimse://`) is the Workload
Identifier URI form defined by the IETF WIMSE working group
(draft-ietf-wimse-identifier) — it is a single named constant in
`gateway/constants.py`. The gateway checks that scheme, and a subject pin
matches the full identifier exactly, as that draft specifies. The
optional `organization_principals` mapping is a deliberate policy
exception to that: it matches one organization's complete prefix,
anchored at `/agent/`. The optional channel mapping in Step 3 does not
match the identifier at all.
